# What is the Model Context Protocol (MCP)?
Source: https://modelcontextprotocol.io/docs/2026-07-28/getting-started/intro

MCP (Model Context Protocol) is an open-source standard for connecting AI applications to external systems.

Using MCP, AI applications like Claude or ChatGPT can connect to data sources (e.g. local files, databases), tools (e.g. search engines, calculators) and workflows (e.g. specialized prompts)—enabling them to access key information and perform tasks.

Think of MCP like a USB-C port for AI applications. Just as USB-C provides a standardized way to connect electronic devices, MCP provides a standardized way to connect AI applications to external systems.

![Diagram of MCP as a standardized protocol between AI applications (chat interfaces, IDEs and code editors, and other AI applications) and data sources and tools (data and file systems, development tools, and productivity tools), with bidirectional data flow on both sides](https://mintcdn.com/mcp/bEUxYpZqie0DsluH/images/mcp-simple-diagram.png?fit=max\&auto=format\&n=bEUxYpZqie0DsluH\&q=85\&s=35268aa0ad50b8c385913810e7604550)

## What can MCP enable?

* Agents can access your Google Calendar and Notion, acting as a more personalized AI assistant.
* Claude Code can generate an entire web app using a Figma design.
* Enterprise chatbots can connect to multiple databases across an organization, empowering users to analyze data using chat.
* AI models can create 3D designs on Blender and print them out using a 3D printer.

## Why does MCP matter?

Depending on where you sit in the ecosystem, MCP can have a range of benefits.

* **Developers**: MCP reduces development time and complexity when building, or integrating with, an AI application or agent.
* **AI applications or agents**: MCP gives them access to an ecosystem of data sources, tools and apps, which enhances their capabilities and improves the end-user experience.
* **End-users**: MCP results in more capable AI applications or agents that can access user data and take actions on the user's behalf when necessary.

## Broad ecosystem support

MCP is an open protocol supported across a wide range of clients and servers. AI assistants like [Claude](https://claude.com/docs/connectors/building) and [ChatGPT](https://developers.openai.com/api/docs/mcp/), development tools like [Visual Studio Code](https://code.visualstudio.com/docs/copilot/chat/mcp-servers), [Cursor](https://cursor.com/docs/context/mcp), [MCPJam](https://docs.mcpjam.com/getting-started), and many others all support MCP — making it easy to build once and integrate everywhere.

## Start Building

> [card] [Build servers](/docs/2026-07-28/develop/build-server)
>
> Create MCP servers to expose your data and tools

> [card] [Build clients](/docs/2026-07-28/develop/build-client)
>
> Develop applications that connect to MCP servers

> [card] [Build MCP Apps](/extensions/apps/overview)
>
> Build interactive apps that run inside AI clients

## Learn more

> [card] [Architecture](/docs/2026-07-28/learn/architecture)
>
> Learn the core concepts and architecture of MCP

> [card] [Security](/docs/2026-07-28/tutorials/security/security_best_practices)
>
> Understand the security considerations and best practices for MCP

## Community

> [card] [Contributing](/community/contributing)
>
> Learn how to get involved and contribute to MCP